---
name: architecture
description: Create or evaluate an architecture decision record (ADR). Use when choosing between technologies (e.g., Kafka vs SQS), documenting a design decision with trade-offs and consequences, reviewing a system design proposal, or designing a new component from requirements and constraints.
argument-hint: "<decision or system to design>"
---

# /architecture

> If you see unfamiliar placeholders or need to check which tools are connected, see [CONNECTORS.md](../../CONNECTORS.md).

Create an Architecture Decision Record (ADR) or evaluate a system design.

## Usage

```
/architecture $ARGUMENTS
```

## Modes

**Create an ADR**: "Should we use Kafka or SQS for our event bus?"
**Evaluate a design**: "Review this microservices proposal"
**System design**: "Design the notification system for our app"

See the **system-design** skill for detailed frameworks on requirements gathering, scalability analysis, and trade-off evaluation.

## Output — ADR Format

```markdown
# ADR-[number]: [Title]

**Status:** Proposed | Accepted | Deprecated | Superseded
**Date:** [Date]
**Deciders:** [Who needs to sign off]

## Context
[What is the situation? What forces are at play?]

## Decision
[What is the change we're proposing?]

## Options Considered

### Option A: [Name]
| Dimension | Assessment |
|-----------|------------|
| Complexity | [Low/Med/High] |
| Cost | [Assessment] |
| Scalability | [Assessment] |
| Team familiarity | [Assessment] |

**Pros:** [List]
**Cons:** [List]

### Option B: [Name]
[Same format]

## Trade-off Analysis
[Key trade-offs between options with clear reasoning]

## Consequences
- [What becomes easier]
- [What becomes harder]
- [What we'll need to revisit]

## Action Items
1. [ ] [Implementation step]
2. [ ] [Follow-up]
```

## If Connectors Available

If **~~knowledge base** is connected:
- Search for prior ADRs and design docs
- Find relevant technical context

If **~~project tracker** is connected:
- Link to related epics and tickets
- Create implementation tasks

## Tips

1. **State constraints upfront** — "We need to ship in 2 weeks" or "Must handle 10K rps" shapes the answer.
2. **Name your options** — Even if you're leaning one way, I'll give a more balanced analysis with explicit alternatives.
3. **Include non-functional requirements** — Latency, cost, team expertise, and maintenance burden matter as much as features.
